## Contributing to documentation

The documentation for the CLI lives at [platform.claude.com/docs/en/api/sdks/cli](https://platform.claude.com/docs/en/api/sdks/cli). To suggest changes, open an issue.

## Setting up the environment

To set up the repository, run:

```sh
$ ./scripts/bootstrap
$ ./scripts/lint
```

This will install all the required dependencies and build the CLI.


## Modifying/Adding code

Most of the CLI's command code is generated from the API spec. Modifications to generated code will be persisted between generations, but may result in merge conflicts between manual patches and changes from the generator.

## Running the CLI locally

Use the `scripts/run` script to build and run the CLI from source:

```sh
$ ./scripts/run messages create --help
```

To produce a standalone binary instead, run `./scripts/build`, which places an `ant` binary in the repository root.

## Linking different Go SDK versions

The CLI is built on the [Anthropic Go SDK](https://github.com/anthropics/anthropic-sdk-go). You can link the CLI against a different version of the SDK using the `./scripts/link` script.

To link to a specific version from a repository (version can be a branch, git tag, or commit hash):

```sh
$ ./scripts/link github.com/org/repo@version
```

To link to a local copy of the SDK:

```sh
$ ./scripts/link ../path/to/anthropic-go
```

If you run the link script without any arguments, it will default to `../anthropic-go`. Run `./scripts/unlink` to undo.

## Running tests

Tests run against a mock server set up from the OpenAPI spec. Most of the time the test script manages the mock server for you:

```sh
$ ./scripts/test
```

To run the mock server yourself (for example, to run the CLI against it manually), use:

```sh
$ ./scripts/mock
```

## Formatting

This repository uses the standard gofmt code formatter:

```sh
$ ./scripts/format
```

## Re-recording the README demo

The demo GIF at the top of the README is recorded with [VHS](https://github.com/charmbracelet/vhs) from [`.github/demo.tape`](.github/demo.tape). After changing the tape or the examples it shows, re-record it with:

```sh
$ ./scripts/record-demo
```

## License

By contributing to this repository, you agree that your contributions are licensed under the Apache License, Version 2.0 (see [LICENSE](LICENSE)).
