# Migration guide

To upgrade to version 2 of the CLI, follow the [migration guide](https://platform.claude.com/docs/en/api/migration-2026-10-21#cli) in the Claude API docs.
