# ant — Claude Platform CLI

[![GitHub release](https://img.shields.io/github/v/release/anthropics/anthropic-cli)](https://github.com/anthropics/anthropic-cli/releases)
[![Homebrew](https://img.shields.io/badge/homebrew-anthropics%2Ftap%2Fant-FBB040?logo=homebrew&logoColor=white)](https://github.com/anthropics/homebrew-tap)

`ant` is the official CLI for the [Claude Platform](https://platform.claude.com/docs/en/api). It puts the Claude API in your terminal — send messages, manage agents and sessions, upload files, and script against every API endpoint.

![Demo of the ant CLI](.github/demo.gif)

## Documentation

Full documentation is available at **[platform.claude.com/docs/en/api/sdks/cli](https://platform.claude.com/docs/en/api/sdks/cli)**.

## Installation

<!-- x-release-please-start-version -->

### Installing with Homebrew

```sh
brew install anthropics/tap/ant
```

### Installing with Go

To test or install the CLI locally, you need [Go](https://go.dev/doc/install) version 1.22 or later installed.

```sh
go install 'github.com/anthropics/anthropic-cli/v2/cmd/ant@latest'
```

Once you have run `go install`, the binary is placed in your Go bin directory:

- **Default location**: `$HOME/go/bin` (or `$GOPATH/bin` if GOPATH is set)
- **Check your path**: Run `go env GOPATH` to see the base directory

If commands aren't found after installation, add the Go bin directory to your PATH:

```sh
# Add to your shell profile (.zshrc, .bashrc, etc.)
export PATH="$PATH:$(go env GOPATH)/bin"
```

<!-- x-release-please-end -->

## Getting started

Log in with your Claude Console account:

```sh
ant auth login
```

Or set the `ANTHROPIC_API_KEY` environment variable to an API key from the [Claude Console](https://platform.claude.com/settings/keys).

To hand the CLI a key from a secret manager without putting it in the environment, pipe it on stdin:

```sh
op read op://vault/anthropic/api-key | ant --api-key-stdin models list
```

Then send your first message:

```sh
ant messages create \
  --max-tokens 1024 \
  --message '{role: user, content: "Hello, Claude"}' \
  --model claude-opus-5-6
```

Structured flags accept relaxed JSON or YAML, so unquoted keys are fine.

### Claude Models on Google Cloud (Anthropic managed)

Sign in with Google and name your workspace; the CLI then sends requests through the Google Cloud gateway and keeps the Google access token fresh:

```sh
gcloud auth application-default login

export ANTHROPIC_GOOGLE_CLOUD_PROJECT=my-project
export ANTHROPIC_GOOGLE_CLOUD_WORKSPACE_ID=wrkspc_...
ant models list
```

The same settings are available as `--google-cloud-project`, `--google-cloud-workspace-id` and `--google-cloud-location` (default `global`). The project defaults to the one your Google credentials carry. Any credentials Google's Application Default Credentials find are used, including a service account key named by `GOOGLE_APPLICATION_CREDENTIALS`. An API key, an auth token or a profile named with `--profile` takes precedence; `ant auth status` shows which is in use. Google credentials are sent only to the gateway: `--base-url` and `ANTHROPIC_BASE_URL` are not used, and `--google-cloud-base-url` (`ANTHROPIC_GOOGLE_CLOUD_BASE_URL`) overrides the gateway URL. `ant beta:worker` is not supported on Google Cloud.

### Claude Platform on AWS

Name your region and workspace; the CLI then sends requests through the Claude Platform on AWS gateway, signed with your AWS credentials:

```sh
export AWS_REGION=us-east-1
export ANTHROPIC_AWS_WORKSPACE_ID=wrkspc_...
ant models list
```

The same settings are available as `--aws-region` and `--aws-workspace-id`. Either flag, `ANTHROPIC_AWS_WORKSPACE_ID` or an AWS API key selects AWS; `AWS_REGION` and `AWS_PROFILE` on their own don't, since most AWS machines set them for other reasons. The region defaults to `AWS_REGION`, then `AWS_DEFAULT_REGION`. Any credentials the AWS default credential chain finds are used, including `AWS_PROFILE`, environment keys and an IAM role. To use an API key generated in the AWS Console instead, set `ANTHROPIC_AWS_API_KEY` or pipe it to `--aws-api-key-stdin`. The key works only in the region it was generated in, so set the region to match. `ANTHROPIC_API_KEY`, an auth token, a profile named with `--profile` or Google Cloud settings take precedence; `ant auth status` shows which is in use. AWS credentials are sent only to the gateway: `--base-url` and `ANTHROPIC_BASE_URL` are not used, and `--aws-base-url` (`ANTHROPIC_AWS_BASE_URL`) overrides the gateway URL. `ant beta:worker` is not supported on AWS.

### Claude in Microsoft Foundry

Name your resource and set an API key from the Foundry portal. The CLI then sends requests to that resource:

```sh
export ANTHROPIC_FOUNDRY_RESOURCE=my-resource
export ANTHROPIC_FOUNDRY_API_KEY=...
ant messages create \
  --max-tokens 1024 \
  --message '{role: user, content: "Hello, Claude"}' \
  --model claude-opus-5-6
```

`--model` takes the name of your deployment, which defaults to the model ID. To use Microsoft Entra ID instead of an API key, set an access token:

```sh
export ANTHROPIC_FOUNDRY_AUTH_TOKEN="$(az account get-access-token --resource https://ai.azure.com --query accessToken -o tsv)"
```

The CLI doesn't refresh the token, so set it again when it expires.

`--foundry-resource` also sets the resource, and `--foundry-api-key-stdin` and `--foundry-auth-token-stdin` read the key or the token from standard input. A key, a token or `--foundry-resource` selects Foundry; `ANTHROPIC_FOUNDRY_RESOURCE` on its own doesn't, since a Claude Code setup can export it with no key or token. When both a key and a token are set, the piped one is used; when both come from the environment, the token is used, as in Claude Code, and the CLI prints a note. `ANTHROPIC_API_KEY`, an auth token, a profile named with `--profile`, Google Cloud settings and AWS settings take precedence, and `ant auth status` shows which is in use. Foundry credentials are sent only to your resource, so `--base-url` and `ANTHROPIC_BASE_URL` are not used. `ANTHROPIC_CUSTOM_HEADERS` is not applied either. To send requests to another URL, set `--foundry-base-url` (`ANTHROPIC_FOUNDRY_BASE_URL`) in place of the resource, and include the `/anthropic` path. [Claude in Microsoft Foundry](https://platform.claude.com/docs/en/build-with-claude/claude-in-microsoft-foundry) lists the features available there. `ant beta:worker` is not supported on Foundry.

### Amazon Bedrock

Name your region. The CLI then sends requests to Amazon Bedrock in that region, signed with your AWS credentials:

```sh
export ANTHROPIC_BEDROCK_REGION=us-east-1
ant beta:bedrock:agents list
```

`--bedrock-region` also sets the region. Nothing else selects Bedrock: `AWS_REGION`, `AWS_PROFILE` and `AWS_BEARER_TOKEN_BEDROCK` on their own don't, since AWS machines set them for other tools. Any credentials the AWS default credential chain finds are used, including `AWS_PROFILE`, environment keys and an IAM role. If `AWS_BEARER_TOKEN_BEDROCK` is set, the CLI sends its value as a bearer token instead of signing requests, so unset it to sign with AWS credentials. `ANTHROPIC_API_KEY`, an auth token, a profile named with `--profile`, Google Cloud settings, AWS settings and Foundry settings take precedence, and `ant auth status` shows which is in use.

The `beta:bedrock:*` commands go to `https://bedrock.{region}.amazonaws.com/anthropic`. They run only on Bedrock: when other credentials are in use, they stop before sending anything and name those credentials. The one exception is `--base-url` on the command line, with credentials that are sent there. Other commands go to `https://bedrock-runtime.{region}.amazonaws.com`, which serves `ant messages create`; `--model` takes a Bedrock model ID there, such as `us.anthropic.claude-sonnet-5-6`. `--workspace-id` (`ANTHROPIC_WORKSPACE_ID`) is still sent as the `anthropic-workspace-id` header.

AWS credentials are sent only to Bedrock, so `--base-url` and `ANTHROPIC_BASE_URL` are not used. `ANTHROPIC_CUSTOM_HEADERS` is not applied either. To send requests to another URL, set `--bedrock-base-url` (`ANTHROPIC_BEDROCK_BASE_URL`). It replaces both URLs and is used exactly as given, so include the `/anthropic` path if the `beta:bedrock:*` commands need it there. `ant beta:worker` is not supported on Bedrock. To attach to a session there, run `ant beta:bedrock:sessions connect` in place of `ant beta:sessions connect`.

`ant apply` manages agents and memory stores on Bedrock, from the same files as elsewhere, and sends its requests where the `beta:bedrock:*` commands go. It stops at a skill, an environment, a vault or a deployment, which Bedrock doesn't have.

## Requirements

macOS, Linux, or Windows.

## Contributing

See [CONTRIBUTING.md](./CONTRIBUTING.md). The [`sandboxes/`](./sandboxes/README.md) directory, the pieces for running Claude Managed Agents self-hosted sandboxes, is a separate Go module with its own README.

## License

This project is licensed under the Apache License, Version 2.0. See the [LICENSE](LICENSE) file for details. Versions released before the change from the MIT License, and third-party contributions merged before it, remain under the MIT License. See [LICENSE-MIT](LICENSE-MIT).
