# Security Policy

Thank you for helping us keep the SDKs and systems they interact with secure.

## Reporting Security Issues

This SDK is maintained by [Anthropic](https://www.anthropic.com/).

The security of our systems and user data is Anthropic’s top priority. We appreciate the work of security researchers acting in good faith in identifying and reporting potential vulnerabilities.

Our security program is managed on HackerOne and we ask that any validated vulnerability in this functionality be reported through their [submission form](https://hackerone.com/4f1f16ba-10d3-4d09-9ecc-c721aad90f24/embedded_submissions/new).

## Anthropic Bug Bounty

Our Bug Bounty Program Guidelines are defined on our [HackerOne program page](https://hackerone.com/anthropic).
